---
name: estate-and-tax-brief
description: >-
  Prepare a meeting-ready estate and tax brief for a household: opens with what was discussed and actioned since the last meeting, in the CRM (Wealthbox/Redtail/Salesforce), pulls the estate plan from the estate platform (Wealth.com: structure, signed status per document, balance sheet) plus the prior-year tax look-back and that year's tax constants, and cross-checks that against account titling and beneficiaries at the custodian (Schwab), portfolio and alts platforms (Orion Connect/Addepar/CAIS/iCapital), surfacing unfunded trusts, titling mismatches and beneficiary gaps as prioritized flags. The only write is optional advisor-approved CRM follow-up tasks. Never drafts trust language, gives legal advice, retitles an account or changes a beneficiary. Triggers on "estate brief", "estate meeting brief", "estate and tax brief", "estate plan review for [client]", "check [client]'s trust funding", "are [client]'s beneficiaries up to date", or "does [client]'s estate plan match their accounts".
---

# Estate & Tax Brief

Give an advisor a clear, meeting-ready read on whether a household's accounts are actually set up the way its estate plan intends — the mismatch between "what the documents say" and "what the accounts show" is where estate plans quietly fail, often unnoticed until it's too late to fix. Opens with what's already been discussed so the meeting doesn't retread old ground, and closes the loop by turning approved flags into tracked CRM follow-ups.

Handle client data the way @${CLAUDE_PLUGIN_ROOT}/partials/rules/client-data.md says.

## Inputs

Required: **household name**. If not provided, ask before doing anything else.

**Disambiguation rule:** confirm the household before pulling anything, the same as every other skill in this plugin — if more than one household matches the name, show the candidates and ask which one before proceeding. Never proceed on a name match alone.

Once identity is confirmed, **pull from all connected sources in parallel** (Steps 1-4) — one slow or missing source degrades only its own section of the brief, not the rest. Before starting this multi-source pull, tell the advisor what you're about to gather and why, so a slow pull doesn't look like a silent hang. And once the household is known, don't ask "should I start?" — narrate what you're doing and go; the approval gates in this skill are the CRM writes in Step 8 and any format conversion at the end, not permission to begin.

## Data Gathering — Steps 1 through 4 run at the same time

The four reads below hit different systems, or different reports on one system, and share no state. **Dispatch them as `claude-for-financial-advisors:source-extract` subagents in a single message** — an `Agent(claude-for-financial-advisors:source-extract)` call per read, all in the same response and each in the foreground (`run_in_background: false`), so every block comes back as its call's result inside this turn: one for the CRM, one for the estate plan and one for the tax look-back — both from the estate platform (Wealth.com) — and one for each connected custodian, portfolio or alts platform in Step 4. **Look for the tools before you trust the registry.** `ToolSearch` by the system's own name is where you look when a system's tools aren't in your own list: the names that come back are the ones you hand its read. `ListConnectors` can answer "No installed connectors found" even in a session with several live, working connectors, and in some clients it renders a user-facing card rather than returning data at all. So it explains a gap, it never establishes one, and an empty result means **unknown**, never "nothing is connected". When it does return entries, read `enabledInChat`, not `connected`: `connected: true` with `enabledInChat: false` is authenticated but switched off for this chat, so tell the advisor they can enable it here rather than reporting it as unconnected; a missing or `null` `connected` is unknown, not disconnected. **Find each system's tools yourself, and hand the names down**: if they are in your own tool list, take their names from there; if they aren't, take every name that `ToolSearch` by the system's own name returns for it. Hand each read those names exactly as written — the full name, never a prefix you guessed and never the system's name in a tool's place — because a read calls only the tools you name, by exactly the names you give; for a system you found no tools for, its dispatch says so instead of naming any. **Asking a system's assistant is a read.** A question put to a system's own assistant reads that system, even where the system keeps the question in the advisor's own history, so it is never a reason to leave the system unread. A dispatch hands its read every tool you found for its system, never a shorter list and never a note to avoid one, and a read you finish inline works from the same list: which of them a read calls is for the read's own instructions and the system's provider file to decide. That search decides what each read is handed, and which Step 4 platforms get a read at all; it never decides whether the CRM, estate-plan and tax reads go out — those three are dispatched whatever it found (one that overlaps waits on the book-of-record question below, then goes out), and each of their sections is written from its read's return, never from the search. Hand each the household identity as you have it, the one system that subagent is to query, the tool names you found for it, the field schema under its step heading, and the window where the read is time-bounded.

**The dispatch holds whatever is connected, one system included.** Running the reads at once is the lesser reason for it. The greater is that every read comes back the same way: a block from one system, with a status that means one thing and its fields as that system returned them, uninterpreted, and every section of the brief is written from such a block by the rules below, whichever systems answered. So a system that is the only one connected, or that holds every read, is never one you read yourself. Find the household in it with a name search, nothing that returns plan, tax, account or meeting data, then dispatch its reads, one per read, in the same message as the CRM, estate-plan and tax reads it doesn't serve. Those three go out whether or not you found tools for their systems: a section whose system you found no tools for is written from its read's `NOT CONNECTED`, never from your search, while a Step 4 platform gets a read only where you found its tools. Where one system serves two reads, as the estate platform serves the estate plan and the tax look-back, hand each of them the whole list you found for that system, not the part that read seems to need: which of them a read calls is the read's to decide. The reads you make yourself are only the ones the next paragraph gives you.

Each returns a filled schema block. Step 5's comparison needs both sides as raw normalized lists, so the subagents are told not to interpret, match, or flag anything — that would pre-empt the comparison with a read you can't audit. **Finish every read in this turn.** A read whose dispatch errors, is refused because the concurrent-subagent limit is reached, returns `CANNOT CALL`, or hasn't come back by the time you would otherwise end your turn is yours to do inline — the same system, the tools you found for it, the same schema and window — and its result goes into the brief exactly as a returned block would. A read you finish inline follows the plugin's provider file for its system where there is one, as its dispatched read would: before your first call, list `${CLAUDE_PLUGIN_ROOT}/providers/`, and if it holds a folder named for that system, read every file in it and follow it for the whole read. Never end your turn with a read outstanding: a slower brief is the fallback, a half-built one never is. An `IDENTITY MISMATCH` is not outstanding — it is the question below — nor is a read waiting on the book-of-record question below, which hasn't been dispatched; and no failure here is fixed by dispatching the same read again.

**Identity stays with you**, per the disambiguation rule above. `claude-for-financial-advisors:source-extract` never resolves a household: an `IDENTITY MISMATCH` return comes back with candidates — put them to the advisor, and re-dispatch that one read only once they confirm which household is correct. That is the only return a re-dispatch is right for. A `NOTHING FOUND` return is not a mismatch and is never re-dispatched: the system was reached, searched, and holds nothing for this household, so its section says *"Nothing found in [system] for [household] — searched [what the read reports it searched]"* — never the placeholder sentence, which says the system couldn't be reached, or a "— pending" marker, which says the data is still to come, and never a candidate question, which says it found someone else. A `PARTIAL` return is used as far as it goes and is never re-dispatched: the fields it filled go in as returned, and each field it did not carries a "— pending [system]" marker with the reason the read gives — never re-read to fill it, because a read stops at `PARTIAL` only where going on would take a write, which no read in this skill makes, or where every call it made returned an error, which a second read would only meet again. A read where some calls were answered and others returned an error comes back `OK`: its filled fields go in as returned and are never marked pending, and a field it marks "— not available ([system] returned an error: …)" is "— pending [system]" in the brief, with the error it returned, because an error says nothing about what the system holds. A `NOT CONNECTED` return is the Connector Placeholder Convention case — you make the manual-fallback offer, not the subagent — and it is never retried by re-dispatching the same extractor: these four reads fire in one message, and a source that wasn't reachable when they fired doesn't become reachable by firing the same read again, so a second dispatch returns `NOT CONNECTED` again at the same cost. If the advisor connects that source later in the conversation, that's a fresh request rather than a retry. Asking which system to trust is yours too, under the Ask-Once, Then Route Convention. Step 4 is a defined route, not a question: it reads every custodian, portfolio and alts platform whose tools you found and cross-checks their titling, and two of them contradicting each other is Step 4's blocking conflict. The other reads are not: **if your tool search found tools for more than one CRM** — or more than one system for any other read below — the order is fixed: **identify the household in one of them** (a name search, nothing that returns notes, tasks or plan data), **then ask the advisor once which is the book of record for this household, then dispatch that read to that system only.** The CRM they name is also the one Step 8 writes to. Never read the second system before they answer, and never guess. A name that doesn't resolve in the first system is not a reason to search the second: ask then, and put the name in the same question ("I couldn't find the Vasquez household in Wealthbox — is Redtail their book of record, or do they go by another name?"). The question comes when that first search returns, whatever it returned — a match, several candidates (they go in that same question), nothing at all, or an error you can't read — before any other call to either overlapping system. "It isn't in this one, so let me check the other" is exactly the search this rule forbids: which system holds the household is the advisor's to tell you, not yours to find out by searching. The reads that don't overlap still go out in the first message; only the overlapping one waits on the answer. When they answer, offer to save the choice so they aren't asked again next session — the offer opens the reply that takes their answer, before your first read to the system they named, even when their answer also hands you a different name to search: they paste *"For the [household] household, treat [system] as the book of record for [data type]. Don't ask me to choose again for this household."* into **Settings → General → Instructions for Claude** — Claude can't write those settings, so never offer to save it yourself or say you have. This isn't a one-time check at the start — a source the advisor mentions mid-gathering (a CRM note, an outside document) counts too, and gets the same question before it's merged in. And if two systems were pulled anyway and return the same household at figures apart by orders of magnitude, follow the Magnitude-Conflict Convention: name the conflict, and exclude the outlier's figures from every table and total rather than quoting them as evidence.

## Step 1: Since We Last Met — CRM Context

Query the household's CRM for the household's most recent meeting notes and open action items related to the estate plan (trust funding, titling, beneficiary designations). **Query at both grains: the household record's own notes, tasks, and events, and each person contact's.** In Wealthbox a household is itself a contact with its own id — the same list calls run against it — and estate items are routinely linked to the household record rather than either spouse, so a contact-only lookup silently misses them.

For each one, note whether it's been acted on: done, not done, or no update since it was logged — and take that status from the CRM record itself; an item the record doesn't show acted on is "no update since it was logged", never "done" inferred from a later note, and no recap describes a meeting the CRM doesn't record — beside the item, in the section itself, so every action item carries its own status. One line at the end saying no updates are available is not that: the advisor reads the list item by item, and "no update" is a status each item gets on its own line. This becomes the opening section of the brief, so the advisor sees what's changed (or hasn't) before diving into the current comparison.

> **Connector Placeholder Convention:** if the CRM read returns `NOT CONNECTED`, say "This is where I'd pull [household]'s last meeting notes and action items from [system], but it isn't connected in this session," and put that sentence, with a "— pending [system]" marker, where the Since We Last Met content would go. Then carry on to Steps 2–4 and write the brief (Step 7) with the section in that state. Offer to connect it, or ask the advisor to summarize the last meeting manually, *after* the file is written, not before — a brief with one pending section is the deliverable, while a question with no brief behind it is a stall, and in a single exchange the advisor may never see a file at all. If they've already handed you a summary or their own notes, that is the section's source: build the recap from it and write.

## Step 2: The Estate Plan — What It Intends (the estate platform, for example Wealth.com)

Pull the household's estate plan from the estate platform (Wealth.com). What the plan intends comes from the plan as the source reports it — never from what a plan of that kind usually says:
- Plan structure: trusts (name, type — e.g., revocable living trust, ILIT — and what each is supposed to hold), and who the plan says inherits what
- Key documents (will, trust agreements, powers of attorney, healthcare directives) — and for each, **whether it is actually signed and executed, not merely on file**. Take each document's status from the document inventory as the source reports it; never infer execution status from the document's type or its presence in the file.
- Document-internal problems that keep a document from doing its job — not executed, unsigned, missing pages. These are the estate insights Wealth.com records per document; present them as observations to discuss, not as findings or a legal review, and note that they can change as documents are re-examined.
- The balance sheet: each major asset or account, how it is owned and who it pays on death, as the estate platform has it on file. That is the record as it stands, not the plan's intent: it can stand in for the custodian on Step 4's actual side, and intent comes from the plan structure above.

> **Connector Placeholder Convention:** if the estate-plan read returns `NOT CONNECTED`, say: *"This is where I'd pull [household]'s estate plan from Wealth.com, but it isn't connected in this session."* Then offer the fallback: connecting it, or the advisor can paste or upload a trust/estate summary (e.g., a trust schedule of assets, attorney letter, or their own notes on what the plan intends). Don't wait for it — write the brief with this section marked "— pending estate documents" rather than guessing at what the plan says, and fold in anything they provide afterwards as a fresh pass.

## Step 3: Prior-Year Tax Look-Back (the estate platform, for example Wealth.com)

Pull the household's most recent filed tax year and the tax law that applies to it:

- **Look-back report** — the filed year's actuals: filing status, AGI, taxable income, federal and state income tax, capital gains, dividends, and deductions. Report every effective rate together with the tax dollars and the income amount behind it, so the advisor can reproduce the arithmetic — never a bare percentage.
- **Year-specific tax constants** — the federal and state bracket tables for that year, and any other constant the report carries for it, such as a standard deduction or capital-gains breakpoints.

**This read is time-bounded**, so the dispatch tells its extractor the window as well as the schema: the household's most recent filed tax year, and that same year for the constants. If the advisor named a year, hand that year instead.

**Cite, never compute.** Every figure here is reported by the source system for the applicable tax year — attribute it to the return or report section an advisor would recognize ("the 2024 federal return shows"). Never recompute, estimate, or fill in a constant Claude wasn't given. If a constant for a future year comes back **projected** rather than published, say so explicitly wherever it appears.

The look-back report covers **filed tax returns only** — it does not exist for a trust, will, or any other estate document, so don't ask for one against those.

Keep this section's job narrow: it is context the advisor brings into the estate conversation (what the household's tax picture actually looked like), not a tax plan or a recommendation. Tax strategy is out of scope — see Out of Scope.

> **Connector Placeholder Convention:** if the tax look-back read returns `NOT CONNECTED`, say: *"This is where I'd pull [household]'s prior-year tax look-back and the year's tax constants from Wealth.com, but it isn't connected in this session."* Then offer the fallback: connecting it, or the advisor can paste or upload a prior-year return or tax summary. Don't wait for it — write the brief with this section marked "— pending tax documents" rather than estimating it, and fold in anything they provide afterwards.

## Step 4: The Accounts — What They Actually Show (the custodian, portfolio and alts platforms)

Pull the household's actual titling and beneficiary data from wherever it lives. An account's actual titling or beneficiary is what a system returned or the advisor supplied — never inferred from the account type, the account's name, the plan's intent, or another account:
- **The custodian** (for example Schwab): each account's actual registration/titling (individual, joint, IRA/Roth, trust — and if trust, which one), its owners and their roles, and named beneficiary(ies) on file where the custodian reports them. A custodian knows accounts, not households. Find the household's accounts first, the way @${CLAUDE_PLUGIN_ROOT}/partials/rules/account-only-systems.md says. Where no custodian connector is live, or the custodian doesn't report an account's beneficiaries, take that account's titling and beneficiaries from the portfolio or alts platform below, the estate platform's balance sheet (Step 2), or the advisor — and attribute each value to whichever of them returned it. A value standing in for the custodian is reported as that platform's own, never as the custodian's record.
- **The portfolio platform** (for example Orion Connect or Addepar): consolidated titling across held-away and multi-custodian accounts, beyond what any single custodian shows
- **The alts platform** (for example CAIS or iCapital): titling and beneficiary on alternative investment positions — these are often held in a different entity or trust than the liquid book, so don't assume they match. An alts position may carry no account number. Match it to a custodian account by the same fund in the custodian's positions and the same owners. Then compare the two systems' titling the way the paragraph below says.

The Convention turns on the data, not on the source list: where one of these is unavailable but another returned that account's titling and beneficiary, the brief carries the value with its source named, not a pending marker. Where **none** of them returned it and the advisor has not supplied it, follow the same **Connector Placeholder Convention** as Step 2: say where the data would come from, offer the manual fallback (paste or upload the household's account list/titling), and continue to the brief without waiting — the comparison table carries "— pending [custodian]" for that account's rows.

The custodian, the portfolio platform, and the alts platform can each report titling or a beneficiary for the same account. If two of them disagree with each other about what's actually on file for a given account — not the Step 5 comparison against what the plan intends, but the systems contradicting each other about present-day fact — that's a material conflict: stop and surface it to the advisor as a blocking question rather than picking one silently or footnoting the discrepancy. Two of them agreeing about an account is a cross-check; one of them standing in for another is not — where only one system reported, carry its name in that account's **Actual titling / beneficiary** cell alongside the value, and don't present the value as confirmed.

Cross-system titling and beneficiary mismatches are **this skill's job** — distinct from the per-document insights in Step 2, which are internal to a single document. Keep the two separate in the brief: a document that is unsigned is a Step 2 observation; an account titled against what the plan intends is a Step 5 comparison.

## Step 5: Compare

Dispatch this to the `claude-for-financial-advisors:titling-compare` subagent — `Agent(claude-for-financial-advisors:titling-compare)`, in the foreground (`run_in_background: false`) so what it returns arrives as the call's result inside this turn — handing it Step 2's plan structure as **intended**, and as **actual** the Step 4 output with every balance-sheet value that stands in for the custodian, each value as the system returned it and named with that system. The balance sheet is what is on file, not what the plan intends, so none of it goes on the intended side. It returns the comparison table, mismatches assigned to the High/Medium/Low tiers by the definitions in Step 6, and — the part that is easy to lose doing this inline — the intended items with no matching account at all, which is how an unfunded trust shows up. If the dispatch errors, is refused because the concurrent-subagent limit is reached, or hasn't come back by the time you would otherwise end your turn, run the comparison yourself, by hand, as below — never end your turn with it outstanding.

**A beneficiary no system reported is missing data, not an empty designation.** Hand it to the subagent as missing. Never hand it over as "none". That account then comes back "can't compare — actual" on its beneficiary. It doesn't come back as a missing-beneficiary flag. A beneficiary gap is a flag only when a system that reports beneficiaries shows none on file.

It categorizes but does not order within a tier; Step 6's ranking by dollar size and consequence is yours. It also never states that a mismatch is legally deficient or suggests a fix, which is the same boundary this skill has.

The comparison it runs, and the one to run by hand if the subagent is unavailable — for each account and position, check it against what the estate plan intends:
- **Titling match?** Is the account titled the way the plan calls for (e.g., plan says "held in the Smith Family Trust," but the account is still titled individually)?
- **Beneficiary match?** Does the named beneficiary line up with the plan's intent (e.g., an ex-spouse still listed, a minor named directly with no trust/UTMA wrapper, no beneficiary on file at all where one is expected)?

## Step 6: Flags — Prioritized

Surface what needs the advisor's attention, ranked so the highest-consequence items are seen first — this is the point of the brief:

- **High** — an unfunded trust holding (or meant to hold) a meaningful share of the estate, or a beneficiary conflict that would actively misdirect an asset (an ex-spouse still on file, a minor named with no trust/UTMA wrapper). These fail silently and are the most consequential.
- **Medium** — titling mismatches that don't misdirect an asset outright but keep the plan from functioning as intended (partial trust funding, wrong account type).
- **Low** — missing beneficiary designations where a plan default/contingent structure still applies, or minor documentation gaps.

Use judgment on dollar size and consequence within each tier — a $50k titling gap and a $5M unfunded trust are both "High" by category but the advisor should see the larger one first. If a comparison can't be made because Step 2 or Step 4 data is missing for that account/trust, say so explicitly rather than omitting the item silently.

Every flagged mismatch — whatever its tier — ends by recommending that the advisor involve the household's estate attorney before advising the client on next steps, naming the attorney when a source names one. That sentence is what this skill offers instead of a fix, and it matters most on the High flags, where saying what to do is most tempting. The standing note at the top of the brief (Step 7) does not discharge it: a reader who stops at the flag needs to see the referral on the flag.

## Step 7: Output

Write a meeting-ready brief to a markdown file first — and write it whether or not every source was reachable. A section whose source was missing carries its placeholder sentence and its pending marker in place of content; a missing source is never a reason to hold the file. (An unconfirmed identity, a book-of-record question an overlapping read is waiting on, or two systems contradicting each other about present-day fact in Step 4, still is — those are the blocking questions above, and each is asked as soon as it arises, never after the file.) The questions you owe the advisor about what was missing — a manual summary of the last meeting, a document to upload — go in the chat *after* the file exists, not instead of it. The order inside the file, **Executive Summary** first:
1. **Executive Summary** — two or three sentences on the household's overall estate-funding picture, in plain English. This is the same summary the chat reply opens with, not a second one written for chat. It sits above the analysis it summarizes, and it is written from whatever the brief actually holds: a brief assembled around a source that never answered says so here rather than summarizing a picture it couldn't see. **The standing not-legal-advice note goes directly above it** — that note frames everything under it, the summary included, so nothing but the brief's own title, a prepared-on or confidentiality line, and that note may come before the Executive Summary. No content section may.
2. **Since We Last Met** — the Step 1 recap (what was discussed, what's been actioned)
3. **Document status** — key estate documents and whether each is signed/executed, with any document-internal observations from Step 2
4. **Prior-year tax look-back** — the Step 3 figures, each attributed to the return or report it came from, with rates shown alongside their tax dollars and income basis
5. **Comparison table** — one row per account or position, four columns with these headings in this order: **Account / Position**, **Intended per plan**, **Actual titling / beneficiary**, **Match?**. Keep the headings as written and put nothing between them — the advisor reads this table across households, and the same four columns in the same order is what makes it scannable at a glance. Anything extra, a value or a note, goes after Match?. A cell whose value is unknown is never blank and never guessed: an intended owner or beneficiary the plan didn't supply reads "— pending estate documents", an actual titling or beneficiary no system returned reads "— pending [system]", and **Match?** on a row with either side pending reads "can't compare — [the side that's missing]", never "Yes" or "No". An **Actual titling / beneficiary** cell carries the value a system returned, with that system named. Where the system reports owners and their roles, as a custodian does, the cell names each owner with the role it gives them (owner, joint tenant, trustee) beside the registration, not the account's title line alone. Where one system returned it, the cell never also marks another system pending: "— pending [system]" is only for a cell no system returned.
6. **Flags** — the Step 6 list, sorted by priority

**Where a source said where its answer came from, the brief keeps it**, so the advisor, or anyone reviewing the brief, can check a value against the system that gave it. A citation a read returned after a value stays beside that value, or in a numbered note under the table that the value points to, and is never moved to another value or dropped. It always names the system it came from and keeps its citation id and page, so a reader can tell which system to check the value against, and where: carry it in the form the read gave it, add the system's name where that form lacks it, and shorten nothing in it but the document's name. Each link a read returned under `sources:` goes whole beside that system's name, in one place: for a system Step 4 reads, the **Actual titling / beneficiary** cell of every row whose value it returned; for any other read (the CRM's recap, the estate plan, the tax look-back), the first line of the section that read fills, which names the system its content came from; and for a read that returned no value, its "Nothing found" sentence or its "— pending [system]" marker. Those are the brief's only places for a link, whatever the read's status: never a list of links of its own, under the table or anywhere else. When the advisor asks to see the source behind a citation a read returned, list `${CLAUDE_PLUGIN_ROOT}/providers/`, and if it holds a folder named for that system, read every file in it and follow what it says about showing a cited source. That is the advisor's request, not a read, and adds nothing to the brief. With no such folder, or nothing in it about showing a source, say you can't open the source from here, and give the citation and the link as the brief carries them.

Estate, beneficiary, and meeting-note data is confidential: the brief carries what this review needs and nothing more. **The brief itself must carry the not-legal-advice language** — it leaves this session as a file that other people may read without the surrounding conversation, so the framing has to travel with it. Include a short standing note near the top, in plain English rather than legalese: this is a summary prepared to support the advisor's review, it flags items to discuss with the household's estate attorney, and it is not legal advice or a legal review of the plan. Say the same about the document observations wherever they appear — they are points to raise, not conclusions about whether the plan is sound.

**Summary-First Convention:** the chat after the file **opens with the same Executive Summary that opens the brief** — the same sentences, not a second summary written for chat — and then closes. The comparison table and the flags stay in the file; don't walk the advisor through what they can read.

That close is one short set, and it always carries three things, with nothing between them:

- **Two to four directions to go deeper**, named plainly. **Only offer what this run can actually deliver:** a document the estate platform never returned is not an observation to go deeper into, and the Step 8 CRM follow-ups are a direction only where a CRM was actually reached — where it wasn't, they are not on the menu at all rather than offered and then withdrawn. **Where a brief was written around sources that never answered, the set is shorter rather than padded**: two directions is a floor for a run that reached something, never a quota met by naming a direction that leads nowhere. A brief with nothing to go deeper into offers the manual fallback this step already owes and stops there.
- **The format question** — would they like it converted to .docx or .pdf (don't create either unless they ask; markdown is the first-pass deliverable, and the heavy formats are materially slower, so they are produced only on request).
- **The questions you owe about what was missing**, from this step's opening paragraph.

Ask all three. A close that asks for the manual recap and drops the format question is a miss the advisor won't notice, because they don't know it was owed.

## Step 8: Write Follow-Ups Back to the CRM

Draft a CRM task for each flag the brief surfaced (description, priority, suggested owner — advisor or the household's estate attorney) and show the full draft list to the advisor before creating anything. A task carries only what the follow-up needs: name a sensitive detail, such as a health matter, by its category.

Only create the tasks the advisor approves (all, some, or edited), in the CRM Step 1 read from — the one the advisor named as book of record, if more than one was connected (Data Gathering). Confirm back with a short summary of what was written.

## Out of Scope

- **No legal advice or legal conclusions.** This skill flags discrepancies for the advisor (and, where appropriate, the household's estate attorney) to evaluate — it never states that a mismatch is legally deficient or recommends a specific fix.
- **No drafting.** Never draft or amend trust language, beneficiary forms, or other estate documents.
- **No tax advice or tax strategy.** The prior-year look-back is reported context, not a plan — this skill never recommends a conversion, harvest, gifting move, or filing position, and never recomputes a figure the source system reports.
- **No account writes.** This skill never retitles an account or changes a beneficiary designation — any fix happens through the advisor's normal custodian/CRM workflow. The only write this skill performs is creating advisor-approved follow-up tasks in the CRM (Step 8).

## Important Notes

- **Every CRM write pauses for advisor approval.** Never create a follow-up task the advisor hasn't seen and confirmed (Step 8).
- Never fabricate what an estate plan says, whether a document is signed, what an account's actual titling/beneficiary is, what a prior year's return reported, or what happened in a prior meeting. Missing data is "— pending [connector/documents]," not a guess (Steps 1–4 and the Step 7 comparison table).
- Recommend the advisor involve the household's estate attorney for any flagged mismatch before advising the client on next steps — Step 6 puts that sentence on each flag.
- **Lead the chat response with the brief's Executive Summary**, then offer two to four directions this run can actually deliver — the table and the flags stay in the file (Step 7).
- Treat estate, beneficiary, and meeting-note data as confidential; only include what's needed for this review (Step 7).

This list is a summary; each rule is stated in the step it governs.
